# swift-lsp

Swift language server (SourceKit-LSP) for Claude Code, providing code intelligence for Swift projects.

## Supported Extensions
`.swift`

## Installation

SourceKit-LSP is included with the Swift toolchain.

### macOS
Install Xcode from the App Store, or install Swift via:
```bash
brew install swift
```

### Linux
Download and install Swift from [swift.org](https://www.swift.org/download/).

After installation, `sourcekit-lsp` should be available in your PATH.

## More Information
- [SourceKit-LSP GitHub](https://github.com/apple/sourcekit-lsp)
- [Swift.org](https://www.swift.org/)
